4 min read

Foreword

4 min read
32 min remaining

The legal profession is at an inflection point. The work is getting more demanding: matters are more complex, clients expect faster turnaround, and hiring is harder than it used to be. At the same time, AI has matured from a curiosity into a practical tool that can help with all three. Firms and legal departments that adopt it thoughtfully now will be better positioned for what comes next.

A 2026 FTI Consulting / Relativity General Counsel Report (opens in new tab) found that 87% of general counsel now report genAI use within their teams, compared with 44% the prior year. The longer-term trajectory is even sharper: CLO gen AI use has climbed from 20% in 2023 to 87% in this year's report. Across drafting, research, diligence, and matter management, the industry has historically been fast to adopt any technology that drives productivity by accelerating repetitive workflows. Today, that's agentic AI: systems that act on the work, not just answer questions about it. The same research found summarization (83%), contract clause identification (63%), and transcription (53%) are the top gen AI use cases inside legal departments today.

At Anthropic, we are seeing this in action (opens in new tab). Legal teams are using Claude for contract review and redlining, legal research, M&A diligence, privacy impact assessments, matter management, regulatory monitoring, and outside counsel oversight. Multiple Claude products can be used by legal teams and law firms: Claude for chat and research, Claude Cowork for matter-level work across files and apps, and Claude for Microsoft 365 for the hours spent in Word, Excel, PowerPoint, and Outlook.

Legal work runs on a broad stack—contract lifecycle systems, research platforms, document management, e-discovery, data rooms, and the firm-specific precedents and house style that sit on top. Claude connects to all of it through three building blocks: MCP connectors (opens in new tab) bring matter data into Claude, practice-area plugins (opens in new tab) bundle the workflows lawyers run most often, and an open-source ecosystem lets in-house teams and firms extend Claude to match how they practice.

Beyond pure legal work, Claude is being used by businesses to manage the day-to-day knowledge work that fills the rest of the workweek, such as triaging email, prepping for meetings, drafting status updates, and other administrative work. Cowork is well suited to this kind of multi-app, multi-step overhead, so the same tool that redlines an NDA in the morning can clear an inbox and prep tomorrow's deposition in the afternoon.

This guide walks through each product, offers customer examples from across the legal industry, and shares tips on how to roll out Claude inside your organization.