2 min read
Getting started
2 min read2 min remaining
The Claude ecosystem for legal spans connectors, plugins, partner MCP apps, and pre-built agent roles for in-house, law firm, and compliance work. All of it runs on the enterprise controls regulated organizations require (opens in new tab), including SSO, SCIM, audit logs (opens in new tab), custom data retention (opens in new tab), and ISO/IEC 42001:2023 certification (opens in new tab).
To explore how Claude fits your firm or legal department, visit our legal solutions page (opens in new tab) or contact your Anthropic account team at sales@anthropic.com (opens in new tab).
Resources
- Legal tutorials on Claude.com (opens in new tab): step-by-step guides covering contract review, NDA triage, legal research workflows, installing the legal plugins, and more.
- Claude skills catalog (opens in new tab): Anthropic's public catalog of community-contributed skills, useful for finding pre-built legal skills before authoring your own.
- Open-source legal plugins repository (opens in new tab): The GitHub repo where Anthropic publishes the legal plugins covered in this guide.
- Blog article: How Anthropic uses Claude for legal work: A look at how our own legal team uses Claude in daily practice across PIAs, marketing review, and contract redlining.