4 min read

How Anthropic's Legal team uses Claude

4 min read
18 min remaining

Anthropic's own legal team has built four Claude-powered workflows into daily practice. Each one targets work that follows a standard shape and gets reviewed by a lawyer before anything moves downstream.

Marketing review

The Marketing Material Self-Review Tool lets go-to-market employees check their own content before sending it to Legal for final review. Marketers paste their draft into a Claude Project (opens in new tab), and Claude analyzes it using a skill that captures the legal team's historical guidance and review framework. The tool flags issues like publicity rights concerns, overstated claims, and statistical accuracy problems, and labels each as low, medium, or high risk. It also suggests fixes before the marketer submits a formal review ticket.

When content does get submitted for formal review, it is triaged to the right lawyer with the pre-flagged issues attached. Turnaround time dropped from two to three days down to 24 hours after the tool went live. Lawyers still read every blog post; the self-review layer just clears the obvious issues so review time can go to the calls that require judgment.

Outside business activity review

The Outside Business Activity Request Form expedites conflict-of-interest review for Anthropic employees who want to consult or join a nonprofit board. Employment lawyers were previously spending significant time on routine COI form reviews; this workflow takes the routine cases off their plate.

Employees fill out a form with their department, manager, and a description of the proposed activity. Claude analyzes the submission against the COI policy framework and sends a recommendation to lawyers via Slack for approval. Where reviewers used to follow up with employees over multiple rounds to surface details, Claude reads the form, asks for more information if needed, and proposes an outcome. The recommendation lands in the legal team's queue with the analysis already completed.

Privacy impact assessments

Writing PIAs from scratch was tedious, even when assessments followed similar patterns. Anthropic's legal team now uses MCP servers to connect Claude to a Google Drive folder of prior PIAs, paired with a Skill that captures the firm's format and the issues to look for in each new assessment.

A lawyer can ask Claude to read the prior assessments, apply the standard concerns from the Skill, and draft a new PIA from that context. The lawyer then reviews and finalizes the document. End-to-end, this new workflow reduces time spent on each PIA from roughly two hours to thirty minutes.

Contract redlining

Comparing contract versions and recommending fallback language is time-consuming work. Claude now compares document versions in Google Docs and Microsoft 365, highlights the changes, and recommends language from the firm's commercial playbook. The team configured Claude to work inside Google Docs and comment with suggested edits in real time, so a reviewer can ask directly in the document whether a piece of language meets the firm's standard, and get an immediate answer.

The team also writes skills to streamline review of specific document types like NDAs and third-party vendor agreements. This workflow has reduced redlining from hours to minutes per agreement.