10 min read

Product overview

10 min read
28 min remaining

Claude shows up to work for lawyers in a few forms: Claude chat, Claude Cowork, Claude for Microsoft 365, Claude Platform, and Claude Managed Agents.

Claude Chat

The Claude web and desktop app, at Claude.ai (opens in new tab), is a chat interface for research and drafting. An associate might use it to summarize a deposition transcript or pressure-test an argument before pulling it into a brief. Use Chat when the work fits inside a single conversation: a question to the model, a research summary, an inline draft. Each conversation is its own session, so Chat is suited to one-off tasks rather than ongoing matters. It is often the first place a new user starts.

Claude Cowork

Claude Cowork (opens in new tab) is a desktop application where Claude works across local files and connected apps to complete multi-step matters. It can read and write local documents, call connected services like iManage, NetDocuments, Box, and Microsoft 365, and coordinate work across files and apps. Use Cowork when the work spans multiple files, multiple apps, or multiple steps — reviewing every contract in a data room, comparing third-party paper against the firm's playbook, or drafting a PIA from a folder of prior assessments. Cowork can run for minutes or hours on a single task, with the lawyer reviewing the output once it is done.

Claude for Microsoft 365

Legal teams can use Claude inside Microsoft 365 in two ways. Add-ins from the Microsoft Marketplace put Claude inside Word, Outlook, Excel, and PowerPoint (opens in new tab), so a lawyer can redline a contract with tracked changes and turn the analysis into a memo without leaving the app. The Microsoft 365 connector (opens in new tab) lets Claude search and analyze content in Outlook, Teams, SharePoint, and OneDrive. Context carries across the suite, so a redline drafted in Word can be turned into a client update without rebuilding anything.

Claude Platform

The Claude Platform (opens in new tab) is Anthropic's API for organizations building their own applications on Claude. Legal engineering teams and legal tech companies use it to embed Claude into contract lifecycle, e-discovery, matter management systems, and other internal software.

Claude Managed Agents

Claude Managed Agents (opens in new tab) allows teams to take any agent it builds on the Claude Platform and have Anthropic run it as a hosted service, with the long-running sessions, scoped permissions, and audit trail handled for them. For example, a Contract Review agent might handle NDA triage across thousands of incoming agreements.

Claude product matrix: when to use what

Claude products compared by use case, users, where they run, and example tasks
SurfaceBest forPrimary usersWhere it runsExample task
Claude.aiConversational drafting, research, and analysis in a chat interfaceAll legal staffBrowser, desktop, mobile"Summarize this deposition transcript and flag inconsistencies."
Claude CoworkCross-app matter work that touches files and multiple toolsAll legal staffClaude desktop app"Review the data room contracts in Box, flag material issues, and produce a diligence summary."
Claude for Microsoft 365In-place drafting, redlining, and comparison across the Microsoft 365 suite; context carries across appsAll legal staffWord, Outlook, Excel, PowerPoint (add-ins); Teams, SharePoint, OneDrive (via M365 connector)"Redline this MSA against our playbook and produce a deviation summary."
Claude Platform (API)Building custom legal applications; embedding Claude into CLM, e-discovery, or matter managementLegal engineering, platform teams, legal tech vendorsAnthropic API, Amazon Bedrock, Google Vertex AI, Microsoft Foundry"Integrate Claude into our CLM to triage incoming third-party paper"
Claude Managed AgentsRunning custom legal agents as hosted cloud services with Anthropic handling the runtimePlatform and legal engineering teamsClaude Platform"Deploy our NDA triage agent as a managed service with scoped permissions and audit tracing."

Customizing Claude: connectors, skills, and plugins

Claude becomes specific to a legal organization through three building blocks. Connectors give it access to the firm's matter data. Skills (opens in new tab) teach it how to complete specific legal tasks in a repeatable way. Plugins (opens in new tab) bundle skills, subagents, and connectors into installable packages for a specific practice area.

MCP Connectors

MCP Connectors give Claude access to a specific data source over the Model Context Protocol (MCP) (opens in new tab), an open standard that lets Claude query the provider's system directly rather than working off an uploaded copy. This matters in legal work, where confidentiality and privilege must be preserved end to end.

Skills

Skills (opens in new tab) are reusable, encoded workflows that teach Claude how to complete specific legal tasks in a repeatable way. They are valuable in legal work, where consistency, oversight and accuracy are not optional.

Skills are best used for work that follows a standard format. An NDA review skill captures the firm's playbook and fallback positions, while a citation skill enforces Bluebook or local format.

Anthropic has pre-built skills for PDF (opens in new tab), Word (opens in new tab), Excel (opens in new tab), and PowerPoint (opens in new tab) creation. Firms can also build their own skills (opens in new tab). Simple skills are written in Markdown with no code; more advanced ones can include executable scripts. Either way, skills are uploaded in Claude.ai settings, Claude Code, or the API.

The connectors most relevant to legal organizations

  • Contract lifecycle & drafting: Docusign, Ironclad, Definely
  • Document management: iManage, NetDocuments
  • Legal research & case law: Trellis, Midpage
  • Deal rooms and transaction documents: Box, Datasite
  • E-discovery and review: Everlaw, Relativity, Consilio
  • Legal AI assistants, skills, and expert network: Harvey, Legora, LawVu, SolveAI
  • Productivity and collaboration: Asana, Google Workspace, Microsoft 365, SharePoint, Slack
  • Public Service: Free Law Project, Courtroom5, Descrybe, Boardwise

Subagents

Subagents are narrowly-scoped helper agents that Claude can delegate to mid-task. Where a skill tells Claude how to do something, a subagent (opens in new tab) is an agent that runs in its own context window with its own system prompt and tool access, completes one bounded job (check a citation, extract a clause, audit defined terms) and reports back. They keep long matters from overloading a single context window and let firms put tighter tool restrictions on the parts of a workflow that touch sensitive systems.

Plugins can package subagents alongside skills and connectors so a practice area ships with the right helpers built in.

Plugins

Plugins bundle skills, subagents, and connectors into a single installable package for a practice area.

Anthropic-built plugins are open source (opens in new tab), so firms can install them as shipped or fork them to swap in their own playbooks and add approval workflows. Partner plugins bring specialized data and provider-built skills into Claude.

Lawyers have different areas of expertise and focus. These plugins expand beyond our initial legal plugin (opens in new tab) launched in early 2026, aligned to more specific practice areas. Here is a list of plugins designed for legal professionals:

  • Commercial Legal. Reviews vendor agreements, NDAs, and SaaS subscriptions against the playbook you taught it, with separate positions for sales-side and purchasing-side work. Tracks renewals, routes escalations, and translates findings for business stakeholders.
  • Corporate Legal. M&A diligence at scale: extracts issues from a data room, builds disclosure schedules, drafts board consents, tracks the closing checklist, and runs tabular review across hundreds of agreements. Modular setup for deals, board work, public company governance, and entity compliance.
  • Employment Legal. Jurisdiction-aware. Reviews hires and terminations, classifies workers, tracks leave deadlines, runs investigations, and drafts policies with state supplements.
  • Privacy Legal. Reviews DPAs against your playbook, triages PIAs and DPIAs, drafts DSAR responses with the right statutory timeline, and watches for drift between what your policy promises and what your practice does.
  • Product Legal. The connective tissue between a Product Review Doc and a launch. Reviews launches against your framework, checks marketing claims for substantiation, triages "can we do this?" questions, and learns what actually blocks a launch at your company.
  • Regulatory Legal. Watches regulatory feeds, filters by your materiality threshold, diffs new rules against your policy library, tracks gaps and comment deadlines, and drafts proposed policy updates for review.
  • AI Governance Legal. Triages AI use cases against your governance tiers, runs impact assessments, reviews vendor AI terms, and checks whether your AI policy has kept pace with your practice. Ships with a policy-starter skill that drafts a firm AI policy from published model policies.
  • IP Legal. Trademark clearance, FTO triage, cease-and-desist drafting and response, DMCA takedowns, OSS compliance, IP clause review, invention intake screening, and portfolio tracking. Loud guardrails on anything that needs a specialist.
  • Litigation Legal. Matter intake, portfolio tracking, legal holds, demand letters, subpoena triage, chronologies, depo prep, privilege logs, claim charts, and brief drafting. Adapts to in-house, firm associate, or solo practice.
  • Law Student. Socratic drilling that won't give you the answer, because the point is learning. Case briefing, outlining, IRAC grading, bar prep with jurisdiction distinctions.
  • Legal Clinic. Client intake, deadline tracking, case memos, and supervisor review queues. Supervisors set a pedagogy dial per practice area that controls how much the plugin does versus how much the student does. Built within ABA Formal Op. 512.
  • Legal Builder Hub. Finds, reviews, installs, and updates community-built legal skills from registries like Lawvable, with a security review, license gate, and freshness check on every install. The trust layer for the open legal skills ecosystem.

Each role can run as a plugin in Cowork and the Microsoft 365 add-ins for desktop use with a human in the loop. Lawyers stay in the workflow, reviewing and approving the agent's outputs before anything moves downstream.